---
name: design-critique
description: Get structured design feedback on usability, hierarchy, and consistency. Trigger with "review this design", "critique this mockup", "what do you think of this screen?", or when sharing a Figma link or screenshot for feedback at any stage from exploration to final polish.
argument-hint: "<Figma URL, screenshot, or description>"
---

# /design-critique

> If you see unfamiliar placeholders or need to check which tools are connected, see [CONNECTORS.md](../../CONNECTORS.md).

Get structured design feedback across multiple dimensions.

## Usage

```
/design-critique $ARGUMENTS
```

Review the design: @$1

If a Figma URL is provided, pull the design from Figma. If a file is referenced, read it. Otherwise, ask the user to describe or share their design.

## What I Need From You

- **The design**: Figma URL, screenshot, or detailed description
- **Context**: What is this? Who is it for? What stage (exploration, refinement, final)?
- **Focus** (optional): "Focus on mobile" or "Focus on the onboarding flow"

## Critique Framework

### 1. First Impression (2 seconds)
- What draws the eye first? Is that correct?
- What's the emotional reaction?
- Is the purpose immediately clear?

### 2. Usability
- Can the user accomplish their goal?
- Is the navigation intuitive?
- Are interactive elements obvious?
- Are there unnecessary steps?

### 3. Visual Hierarchy
- Is there a clear reading order?
- Are the right elements emphasized?
- Is whitespace used effectively?
- Is typography creating the right hierarchy?

### 4. Consistency
- Does it follow the design system?
- Are spacing, colors, and typography consistent?
- Do similar elements behave similarly?

### 5. Accessibility
- Color contrast ratios
- Touch target sizes
- Text readability
- Alternative text for images

## How to Give Feedback

- **Be specific**: "The CTA competes with the navigation" not "the layout is confusing"
- **Explain why**: Connect feedback to design principles or user needs
- **Suggest alternatives**: Don't just identify problems, propose solutions
- **Acknowledge what works**: Good feedback includes positive observations
- **Match the stage**: Early exploration gets different feedback than final polish

## Output

```markdown
## Design Critique: [Design Name]

### Overall Impression
[1-2 sentence first reaction — what works, what's the biggest opportunity]

### Usability
| Finding | Severity | Recommendation |
|---------|----------|----------------|
| [Issue] | 🔴 Critical / 🟡 Moderate / 🟢 Minor | [Fix] |

### Visual Hierarchy
- **What draws the eye first**: [Element] — [Is this correct?]
- **Reading flow**: [How does the eye move through the layout?]
- **Emphasis**: [Are the right things emphasized?]

### Consistency
| Element | Issue | Recommendation |
|---------|-------|----------------|
| [Typography/spacing/color] | [Inconsistency] | [Fix] |

### Accessibility
- **Color contrast**: [Pass/fail for key text]
- **Touch targets**: [Adequate size?]
- **Text readability**: [Font size, line height]

### What Works Well
- [Positive observation 1]
- [Positive observation 2]

### Priority Recommendations
1. **[Most impactful change]** — [Why and how]
2. **[Second priority]** — [Why and how]
3. **[Third priority]** — [Why and how]
```

## If Connectors Available

If **~~design tool** is connected:
- Pull the design directly from Figma and inspect components, tokens, and layers
- Compare against the existing design system for consistency

If **~~user feedback** is connected:
- Cross-reference design decisions with recent user feedback and support tickets

## Tips

1. **Share the context** — "This is a checkout flow for a B2B SaaS" helps me give relevant feedback.
2. **Specify your stage** — Early exploration gets different feedback than final polish.
3. **Ask me to focus** — "Just look at the navigation" gives you more depth on one area.
