---
name: design-system
description: Audit, document, or extend your design system. Use when checking for naming inconsistencies or hardcoded values across components, writing documentation for a component's variants, states, and accessibility notes, or designing a new pattern that fits the existing system.
argument-hint: "[audit | document | extend] <component or system>"
---

# /design-system

> If you see unfamiliar placeholders or need to check which tools are connected, see [CONNECTORS.md](../../CONNECTORS.md).

Manage your design system — audit for consistency, document components, or design new patterns.

## Usage

```
/design-system audit                    # Full system audit
/design-system document [component]     # Document a component
/design-system extend [pattern]         # Design a new component or pattern
```

## Components of a Design System

### Design Tokens
Atomic values that define the visual language:
- Colors (brand, semantic, neutral)
- Typography (scale, weights, line heights)
- Spacing (scale, component padding)
- Borders (radius, width)
- Shadows (elevation levels)
- Motion (durations, easings)

### Components
Reusable UI elements with defined:
- Variants (primary, secondary, ghost)
- States (default, hover, active, disabled, loading, error)
- Sizes (sm, md, lg)
- Behavior (interactions, animations)
- Accessibility (ARIA, keyboard)

### Patterns
Common UI solutions combining components:
- Forms (input groups, validation, submission)
- Navigation (sidebar, tabs, breadcrumbs)
- Data display (tables, cards, lists)
- Feedback (toasts, modals, inline messages)

## Principles

1. **Consistency over creativity** — The system exists so teams don't reinvent the wheel
2. **Flexibility within constraints** — Components should be composable, not rigid
3. **Document everything** — If it's not documented, it doesn't exist
4. **Version and migrate** — Breaking changes need migration paths

## Output — Audit

```markdown
## Design System Audit

### Summary
**Components reviewed:** [X] | **Issues found:** [X] | **Score:** [X/100]

### Naming Consistency
| Issue | Components | Recommendation |
|-------|------------|----------------|
| [Inconsistent naming] | [List] | [Standard to adopt] |

### Token Coverage
| Category | Defined | Hardcoded Values Found |
|----------|---------|----------------------|
| Colors | [X] | [X] instances of hardcoded hex |
| Spacing | [X] | [X] instances of arbitrary values |
| Typography | [X] | [X] instances of custom fonts/sizes |

### Component Completeness
| Component | States | Variants | Docs | Score |
|-----------|--------|----------|------|-------|
| Button | ✅ | ✅ | ⚠️ | 8/10 |
| Input | ✅ | ⚠️ | ❌ | 5/10 |

### Priority Actions
1. [Most impactful improvement]
2. [Second priority]
3. [Third priority]
```

## Output — Document

```markdown
## Component: [Name]

### Description
[What this component is and when to use it]

### Variants
| Variant | Use When |
|---------|----------|
| [Primary] | [Main actions] |
| [Secondary] | [Supporting actions] |

### Props / Properties
| Property | Type | Default | Description |
|----------|------|---------|-------------|
| [prop] | [type] | [default] | [description] |

### States
| State | Visual | Behavior |
|-------|--------|----------|
| Default | [description] | — |
| Hover | [description] | [interaction] |
| Active | [description] | [interaction] |
| Disabled | [description] | Non-interactive |
| Loading | [description] | [animation] |

### Accessibility
- **Role**: [ARIA role]
- **Keyboard**: [Tab, Enter, Escape behavior]
- **Screen reader**: [Announced as...]

### Do's and Don'ts
| ✅ Do | ❌ Don't |
|------|---------|
| [Best practice] | [Anti-pattern] |

### Code Example
[Framework-appropriate code snippet]
```

## Output — Extend

```markdown
## New Component: [Name]

### Problem
[What user need or gap this component addresses]

### Existing Patterns
| Related Component | Similarity | Why It's Not Enough |
|-------------------|-----------|---------------------|
| [Component] | [What's shared] | [What's missing] |

### Proposed Design

#### API / Props
| Property | Type | Default | Description |
|----------|------|---------|-------------|
| [prop] | [type] | [default] | [description] |

#### Variants
| Variant | Use When | Visual |
|---------|----------|--------|
| [Variant] | [Scenario] | [Description] |

#### States
| State | Behavior | Notes |
|-------|----------|-------|
| Default | [Description] | — |
| Hover | [Description] | [Interaction] |
| Disabled | [Description] | Non-interactive |
| Loading | [Description] | [Animation] |

#### Tokens Used
- Colors: [Which tokens]
- Spacing: [Which tokens]
- Typography: [Which tokens]

### Accessibility
- **Role**: [ARIA role]
- **Keyboard**: [Expected interactions]
- **Screen reader**: [Announced as...]

### Open Questions
- [Decision that needs design review]
- [Edge case to resolve]
```

## If Connectors Available

If **~~design tool** is connected:
- Audit components directly in Figma — check naming, variants, and token usage
- Pull component properties and layer structure for documentation

If **~~knowledge base** is connected:
- Search for existing component documentation and usage guidelines
- Publish updated documentation to your wiki

## Tips

1. **Start with an audit** — Know where you are before deciding where to go.
2. **Document as you build** — It's easier to document a component while designing it.
3. **Prioritize coverage over perfection** — 80% of components documented beats 100% of 10 components.
