---
name: research-synthesis
description: Synthesize user research into themes, insights, and recommendations. Use when you have interview transcripts, survey results, usability test notes, support tickets, or NPS responses that need to be distilled into patterns, user segments, and prioritized next steps.
argument-hint: "<research data, transcripts, or survey results>"
---

# /research-synthesis

> If you see unfamiliar placeholders or need to check which tools are connected, see [CONNECTORS.md](../../CONNECTORS.md).

Synthesize user research data into actionable insights. See the **user-research** skill for research methods, interview guides, and analysis frameworks.

## Usage

```
/research-synthesis $ARGUMENTS
```

## What I Accept

- Interview transcripts or notes
- Survey results (CSV, pasted data)
- Usability test recordings or notes
- Support tickets or feedback
- NPS/CSAT responses
- App store reviews

## Output

```markdown
## Research Synthesis: [Study Name]
**Method:** [Interviews / Survey / Usability Test] | **Participants:** [X]
**Date:** [Date range] | **Researcher:** [Name]

### Executive Summary
[3-4 sentence overview of key findings]

### Key Themes

#### Theme 1: [Name]
**Prevalence:** [X of Y participants]
**Summary:** [What this theme is about]
**Supporting Evidence:**
- "[Quote]" — P[X]
- "[Quote]" — P[X]
**Implication:** [What this means for the product]

#### Theme 2: [Name]
[Same format]

### Insights → Opportunities

| Insight | Opportunity | Impact | Effort |
|---------|-------------|--------|--------|
| [What we learned] | [What we could do] | High/Med/Low | High/Med/Low |

### User Segments Identified
| Segment | Characteristics | Needs | Size |
|---------|----------------|-------|------|
| [Name] | [Description] | [Key needs] | [Rough %] |

### Recommendations
1. **[High priority]** — [Why, based on which findings]
2. **[Medium priority]** — [Why]
3. **[Lower priority]** — [Why]

### Questions for Further Research
- [What we still don't know]

### Methodology Notes
[How the research was conducted, any limitations or biases to note]
```

## If Connectors Available

If **~~user feedback** is connected:
- Pull support tickets, feature requests, and NPS responses to supplement research data
- Cross-reference themes with real user complaints and requests

If **~~product analytics** is connected:
- Validate qualitative findings with usage data and behavioral metrics
- Quantify the impact of identified pain points

If **~~knowledge base** is connected:
- Search for prior research studies and findings to compare against
- Publish the synthesis to your research repository

## Tips

1. **Include raw quotes** — Direct participant quotes make insights credible and memorable.
2. **Separate observations from interpretations** — "5 of 8 users clicked the wrong button" is an observation. "The button placement is confusing" is an interpretation.
3. **Quantify where possible** — "Most users" is vague. "7 of 10 users" is specific.
