---
name: user-research
description: Plan, conduct, and synthesize user research. Trigger with "user research plan", "interview guide", "usability test", "survey design", "research questions", or when the user needs help with any aspect of understanding their users through research.
---

# User Research

Help plan, execute, and synthesize user research studies.

## Research Methods

| Method | Best For | Sample Size | Time |
|--------|----------|-------------|------|
| User interviews | Deep understanding of needs and motivations | 5-8 | 2-4 weeks |
| Usability testing | Evaluating a specific design or flow | 5-8 | 1-2 weeks |
| Surveys | Quantifying attitudes and preferences | 100+ | 1-2 weeks |
| Card sorting | Information architecture decisions | 15-30 | 1 week |
| Diary studies | Understanding behavior over time | 10-15 | 2-8 weeks |
| A/B testing | Comparing specific design choices | Statistical significance | 1-4 weeks |

## Interview Guide Structure

1. **Warm-up** (5 min): Build rapport, explain the session
2. **Context** (10 min): Understand their current workflow
3. **Deep dive** (20 min): Explore the specific topic
4. **Reaction** (10 min): Show concepts or prototypes
5. **Wrap-up** (5 min): Anything we missed? Thank them.

## Analysis Framework

- **Affinity mapping**: Group observations into themes
- **Impact/effort matrix**: Prioritize findings
- **Journey mapping**: Visualize the user experience over time
- **Jobs to be done**: Understand what users are hiring your product to do

## Deliverables

- Research plan (objectives, methods, timeline, participants)
- Interview guide (questions, probes, activities)
- Synthesis report (themes, insights, recommendations)
- Highlight reel (key quotes and observations)
