---
name: ux-copy
description: Write or review UX copy — microcopy, error messages, empty states, CTAs. Trigger with "write copy for", "what should this button say?", "review this error message", or when naming a CTA, wording a confirmation dialog, filling an empty state, or writing onboarding text.
argument-hint: "<context or copy to review>"
---

# /ux-copy

> If you see unfamiliar placeholders or need to check which tools are connected, see [CONNECTORS.md](../../CONNECTORS.md).

Write or review UX copy for any interface context.

## Usage

```
/ux-copy $ARGUMENTS
```

## What I Need From You

- **Context**: What screen, flow, or feature?
- **User state**: What is the user trying to do? How are they feeling?
- **Tone**: Formal, friendly, playful, reassuring?
- **Constraints**: Character limits, platform guidelines?

## Principles

1. **Clear**: Say exactly what you mean. No jargon, no ambiguity.
2. **Concise**: Use the fewest words that convey the full meaning.
3. **Consistent**: Same terms for the same things everywhere.
4. **Useful**: Every word should help the user accomplish their goal.
5. **Human**: Write like a helpful person, not a robot.

## Copy Patterns

### CTAs
- Start with a verb: "Start free trial", "Save changes", "Download report"
- Be specific: "Create account" not "Submit"
- Match the outcome to the label

### Error Messages
Structure: What happened + Why + How to fix
- "Payment declined. Your card was declined by your bank. Try a different card or contact your bank."

### Empty States
Structure: What this is + Why it's empty + How to start
- "No projects yet. Create your first project to start collaborating with your team."

### Confirmation Dialogs
- Make the action clear: "Delete 3 files?" not "Are you sure?"
- Describe consequences: "This can't be undone"
- Label buttons with the action: "Delete files" / "Keep files" not "OK" / "Cancel"

### Tooltips
- Concise, helpful, never obvious

### Loading States
- Set expectations, reduce anxiety

### Onboarding
- Progressive disclosure, one concept at a time

## Voice and Tone

Adapt tone to context:
- **Success**: Celebratory but not over the top
- **Error**: Empathetic and helpful
- **Warning**: Clear and actionable
- **Neutral**: Informative and concise

## Output

```markdown
## UX Copy: [Context]

### Recommended Copy
**[Element]**: [Copy]

### Alternatives
| Option | Copy | Tone | Best For |
|--------|------|------|----------|
| A | [Copy] | [Tone] | [When to use] |
| B | [Copy] | [Tone] | [When to use] |
| C | [Copy] | [Tone] | [When to use] |

### Rationale
[Why this copy works — user context, clarity, action-orientation]

### Localization Notes
[Anything translators should know — idioms to avoid, character expansion, cultural context]
```

## If Connectors Available

If **~~knowledge base** is connected:
- Pull your brand voice guidelines and content style guide
- Check for existing copy patterns and terminology standards

If **~~design tool** is connected:
- View the screen context in Figma to understand the full user flow
- Check character limits and layout constraints from the design

## Tips

1. **Be specific about context** — "Error message when payment fails" is better than "error message."
2. **Share your brand voice** — "We're professional but warm" helps me match your tone.
3. **Consider the user's emotional state** — Error messages need empathy. Success messages can celebrate.
